Loading

When you give Claude Code a task to complete in your codebase, Claude will often report back in a succinct way. Underneath the description of what Claude changed, there can be a variety of files that were changed (from small to major changes). Oftentimes, the session that wrote the code changes themselves (and explained them) is not the highest-quality judge of those changes. It's a good practice to give every change a look yourself before you keep it, and then have Claude review it again from a clean context, without this session's history.

Review the actual changes

A diff is the before-and-after of a change: the lines removed and the lines added, file by file. The /diff command opens an interactive viewer of your uncommitted changes in that form, and it can also show what each of Claude's turns changed. If it opens above the prompt, use the up and down arrows to move between files and Enter to open one. If it opens as a panel beside the conversation, click a file to jump to it. The panel hides test files and generated files until you click their count line.

/diff

The most important things that deserve a second look every time are:

  • Changes you didn't ask for. A config value that was edited while Claude was in the file or a rewritten helper method that you didn't mention.
  • Tests that got weaker. If the project you're working in contains tests, identify any that were skipped, deleted, or loosened until they passed.
  • New packages and hard-coded values. A dependency that was added for only one function, a URL or a key written straight into the code.

If the whole change is wrong, run /rewind (or press Esc twice on an empty prompt), pick the prompt that produced it, and choose Restore code and conversation. One limit worth knowing: files changed only by shell commands Claude ran, such as a package install, aren't rolled back. But once Claude has edited a file with its file editing tools in your conversation, rolling back also undoes changes that shell commands make to that file afterward.

The exercise below uses a small signup-form task: Claude's summary on top, the eight files Claude touched underneath.

Loading

Ask for a second opinion

The Explore → Plan → Code → Commit lesson said to have a second reviewer on a change before you commit it. A long session carries everything it has read and decided. That's the context you learned to manage in the previous lesson, and it's exactly the history you don't want in a reviewer. /code-review is that second reviewer: it reviews the change in a clean context, with none of your session's history, and reports what it finds. It edits nothing unless you ask it to.

/code-review

The review runs in the background, anywhere from seconds to a few minutes, and counts against your usage like any other task, so save it for changes that deserve a second look. The findings arrive in your conversation when it finishes. You can also ask in plain words, and Claude can start the same review from the request. If Claude answers inline instead of starting a review, run the command yourself.

Review the changes you just made. Report problems; don't fix anything yet.

For the signup-form change, the review came back with four findings:

Loading

Decide what to do with each finding

Sort each finding into one of three piles:

  1. Fix now. This is a real problem, it matters, and it must be fixed.
  2. Ask why. This is the pile for findings you can't quite verify or that seem off. It's possible for reviewers that are reading code changes cold to also miss things.
  3. Leave it. This is a real problem but small or inconsequential. These can often be batched into a group of fixes that you'll cover in one future session.

To ask why, quote the finding back to Claude and ask Claude to check again. For the second finding above, you would type:

You reported that isValidEmail doesn't trim spaces, but line 4 calls trim(). Check again and tell me whether the finding stands.

Whenever you ask for a fix, it's good to ask for evidence with it:

Fix the first finding: don't skip the empty-email test and restore the original assertion. Then run the tests and show me the output.

If a fix eventually grows into a large change of its own, run the review again.

When it pays off to review things more closely

A simple, one-line change often needs a quick glance at the diff and nothing else. You should use a human review and a Claude review when a change is bigger than you could hold in your head, when it touches something sensitive or does something destructive, and before you hand the work to a teammate.

Try it: sort the four findings

Loading

Recap

  • Read the actual diff of the file changes before you trust the summary alone. Run /diff and look for changes you didn't ask for, weaker tests, and new packages or hard-coded values.
  • Get a second opinion from a clean context with /code-review (or ask in plain words and let Claude start it). The reviewer reports, and Claude doesn't edit unless you ask.
  • Treat each finding as fix now, ask why, or leave it, and ask for evidence with every fix.

When the reviewer flags the same issue a few times, it might be a good idea to write a rule for Claude to read at the start of every session. That file is CLAUDE.md, and it's next.