Loading

Context management

Lesson 67 min
Loading

Context management

SummaryTranscript

Context is Claude's working memory. Every file it reads, every command it runs, every message you send — it all takes up space in the context window.

What is the Context Window?

Think of the context window as the amount of space Claude can hold in its memory. Whenever you enter a prompt, Claude reads a file, runs a tool call, or receives a tool call result, it's all adding to the context window. Since there's a finite amount of space, it becomes important to optimize how you use it.

Diagram showing the context window as a grid of tokens — some taken, most available

What Happens When Context Fills Up

When you approach the limit, the context window is automatically compacted. Compaction summarizes important details and removes unnecessary tool call results to free up space. Note that this process can potentially lose details.

Claude Code showing 'Compacting conversation...' as it summarizes the context

Claude Code displaying a compact summary of the previous conversation including key technical concepts and files

Commands

You can run compaction manually with the /compact command. This compacts everything up to that point. It's handy when you want to free up context space while keeping a memory of what you previously worked on.

The /compact command in Claude Code's autocomplete menu

If you want to completely start from scratch with no memory of the previous session, run /clear. This removes everything.

Running /clear in Claude Code to start a fresh session

To check the state of your context, run the /context command. You'll get a high-level overview of your context size, the categories taking up the most space, and a visual graphic showing the breakdown.

Output of the /context command showing context usage breakdown with a visual bar chart

When to Use Which

A general rule of thumb:

  • Use /compact when you're working on a specific feature and running up against the context limit but need to continue. Keeping the context relevant to your current feature is important.

  • Use /clear when you want to start a new feature. You don't want the previous conversation to introduce bias into something new. For things you want Claude to remember across sessions, put them in your CLAUDE.md file so it doesn't have to rediscover things from scratch.

    A CLAUDE.md file with commands, important notes, and architecture sections

Tips for Saving Context Space

Be specific. A vague prompt might seem smaller, but it actually costs more context in the long run. Without clear instructions, Claude is forced to explore your codebase more and do its own reasoning — which takes up far more context space than a detailed prompt would.

Manage your MCP servers. By default, a connected MCP server loads only its tool names and instructions into context, and Claude loads a tool's full details when it needs that tool. Each server still takes some space, so if you have servers configured for things unrelated to the current project, consider turning them off.

Use subagents. Subagents run in parallel with your main agent but have a completely separate context window. For tasks where you only need the answer — like "where are the authentication endpoints located?" — a subagent does the work and returns just a summary to your main agent, keeping your primary context clean.

Try it now

In a session you've been working in for a while, run /context and find what takes up the most space. If you're continuing the same feature, run /compact. If you're starting something new, run /clear. Run /context again to see what changed.

Recap

Managing context within Claude Code is crucial. Use /compact to summarize long sessions and /clear to start fresh. To use your context window effectively: be specific with your prompts, check what's consuming your current context, and use subagents to delegate tasks where you only need the result.