Claude Academy
AI Fluency
Products
Resources
Search
Loading
AI Fluency
Products
Resources
Courses
Quiz 1 of 1 · Claude Code 101
Course quiz
Academy
/
Courses
/
Claude Code 101
Claude Code 101
Course quiz
Quiz
3 min
Loading
Previous lesson
Hooks
Up next
Completion badge
Quiz 1 of 1 · Claude Code 101
Course quiz
What is Claude Code?
What is Claude Code?
How Claude Code works
Your first prompt
Installing Claude Code
Your first prompt
Daily workflows
The explore → plan → code → commit workflow
Context management
Code review
Customizing Claude Code
The CLAUDE.md file
Subagents
Skills
MCP
Hooks
Quiz
Course quiz
Quiz
Completion badge