Loading
Loading

Hooks

SummaryTranscript

Hooks let you run commands at specific points in Claude Code's lifecycle. The key difference between hooks and everything else covered in this course is that hooks are deterministic — they always run.

Why Use Hooks

You can tell Claude in your CLAUDE.md to run Prettier after every file edit. Most of the time it will. But sometimes it won't. A hook makes it happen every single time, no exceptions.

Common use cases include:

  • Auto-formatting after file edits
  • Logging all executed commands for compliance
  • Blocking dangerous operations like modifying production files
  • Sending yourself notifications when Claude finishes a task

How They Work

Hooks are configured in your settings.json. You pick an event, optionally set a matcher for which tools it applies to, and provide a command to run. Some of the most common events are:

  • PreToolUse — runs before a tool call
  • PostToolUse — runs after a tool call completes
  • UserPromptSubmit — runs when you submit a prompt, before Claude processes it
  • Stop — runs when Claude finishes responding
  • Notification — runs when Claude sends a notification

These are just a few of the events you can hook into — Claude Code supports many more. See the hooks reference for the full list.

You configure them by editing settings.json directly. The /hooks command inside Claude Code opens a read-only list of your configured hooks, so you can check that a new one shows up.

The settings.json file inside the .claude directory with hooks configuration

A Practical Example

The most common hook: auto-formatting after edits. Set a PostToolUse hook with a matcher of "Edit|Write" so it fires after Claude uses the Edit or Write tool. The command runs whichever formatter your project uses. For Prettier, add this to .claude/settings.json (it needs jq):

json
{
  "hooks": {
    "PostToolUse": [
      {
        "matcher": "Edit|Write",
        "hooks": [
          {
            "type": "command",
            "command": "file=$(jq -r '.tool_input.file_path') && npx prettier --write -- \"$file\""
          }
        ]
      }
    ]
  }
}

To test it, ask Claude to edit a file, then check that the file was reformatted.

Blocking with PreToolUse

PreToolUse hooks can block tool calls before they execute. Your hook receives the tool name and input as JSON on stdin. The exit code determines the behavior:

  • Exit code 0 — proceed normally.
  • Exit code 2 — block the action. The stderr message gets fed back to Claude as feedback so it knows why it was blocked and can adjust.
  • Any other exit code — a non-blocking error that gets shown to you but doesn't stop anything.

This is how you enforce hard rules. Block writes to a production config directory. Block bash commands that contain rm -rf. Block commits to main. Whatever your team needs to be guaranteed, not suggested.

A settings.json file showing PreToolUse and PostToolUse hooks with matchers and commands

Sharing Hooks with Your Team

Hooks configured in .claude/settings.json are project-level and can be checked into your repo. This means your entire team gets the same hooks automatically. Use the CLAUDE_PROJECT_DIR environment variable in your commands to reference scripts stored in your project, so they work regardless of Claude's current working directory.

Recap

Hooks give you deterministic control over Claude Code's behavior. Use PostToolUse for auto-formatting and logging. Use PreToolUse to block dangerous operations. Configure them in settings.json and view them with /hooks. And check them into your repo so your team gets them too.

If something needs to happen every time without fail, don't put it in a prompt. Put it in a hook.