Loading

How Claude Code works

Lesson 25 min
Loading

How Claude Code works

SummaryTranscript

Claude Code is different from typical chat applications. Understanding how it works under the hood will help you use it more effectively.

The Agentic Loop

Claude Code is best explained through the agentic loop:

  1. You enter a prompt into Claude Code.
  2. Claude gathers the context it needs by interacting with the model, which returns text or a tool call that Claude Code can execute.
  3. It takes action — for example, editing a file or running a command.
  4. It verifies the results and determines whether they achieve what your prompt set out to do.
  5. If they do, Claude finishes and waits for the next prompt. If they don't, it loops back and tries again until the results are complete and verifiable.

Throughout this loop, you can add context, interrupt, or steer the model to help guide it toward your goal.

Diagram of the agentic loop: Your prompt flows into the loop of Gather context, Take action, and Verify results, with the ability to interrupt, steer, or add context at any point

Context

Claude has a context window that determines how much of your conversation, file contents, command outputs, and more it can store and reference. Once you reach that limit, Claude Code compacts your conversation — automatically determining what it can remove or summarize to bring the context window back down to a usable size.

Tools

Tools are the backbone of how agents work. Most AI assistants simply take text in and return text out. Tools let Claude Code determine when to execute code to get closer to completing a task. This could be a file-reading tool, a web search tool, or any number of other capabilities. Claude Code uses semantic understanding to determine when to call a tool and how to use the output.

Permissions

Claude Code has several permission modes:

  • Manual: Claude asks for explicit permission before editing a file or running a shell command.
  • Accept edits: Files are edited without asking, and common filesystem commands like mkdir, mv, and rm run without asking too. Other commands still require approval.
  • Plan mode: Claude reads files and runs shell commands to explore, without editing your source files, and compiles a plan of action before starting any work.
  • Auto mode: Claude works without routine permission prompts while a classifier checks most actions in the background, targeted at blocking actions that are irreversible, destructive, or aimed outside your environment. When something is blocked, Claude usually finds a safer approach or asks you for the go-ahead.

Which mode a new session starts in depends on your Claude Code version and settings.

Claude Code asking for permission before running a bash command

You can configure all of this in your settings file. Be cautious when skipping permissions — giving Claude Code free rein to run commands means a mistake could be harder to catch before it happens.

Recap

Claude Code combines several agentic concepts: an agentic loop, a managed context window, tools, and configurable permissions — all inside your terminal. It can read your codebase, take action, and verify its own work. That's what makes it fundamentally different from a chat window.