Loading

The CLAUDE.md file

Lesson 810 min
Loading

The CLAUDE.md file

SummaryTranscript

One of the most useful features in Claude Code is the CLAUDE.md file. It gives Claude Code persistent memory about your project.

The Problem It Solves

When you open Claude Code without a CLAUDE.md file, it starts fresh every time. It has to re-explore your codebase, figure out what dependencies are needed, and understand what features are already implemented. Sometimes it makes assumptions, which makes it harder to steer Claude in the right direction.

CLAUDE.md solves this. It's a Markdown file you add to the root of your project, and Claude Code reads it automatically every time you start a session. Think of it as an onboarding script for your codebase. The contents of the CLAUDE.md file are appended to your prompt.

An Example

Here's what a typical CLAUDE.md file looks like:

markdown
# Project

This is a Next.js 15 app using the App Router, Tailwind, and Drizzle ORM.

# Commands
- Dev server: `pnpm dev`
- Run tests: `pnpm test`
- Lint: `pnpm lint`

# Code Style
- Use 2-space indentation
- Prefer named exports
- All API routes go in app/api/
- Use server actions instead of API routes where possible

It's straightforward. Now if you ask Claude Code to create a React component, it already knows to use Tailwind for styling and to follow your code conventions.

A CLAUDE.md file open in VS Code showing project info, commands, and code style rules

CLAUDE.md is for Teams

You can (and should) commit your CLAUDE.md to version control so your team benefits from it. There's actually a hierarchy of memory files depending on who they're for:

  • Project-level CLAUDE.md lives in the root directory of your project. Shared with the team.

  • User-level CLAUDE.md lives in your configuration folder. This one is just for you and applies across all your projects. Put your personal preferences here.

Tips

Save corrections to memory. If you find yourself correcting Claude repeatedly — like telling it to always use server actions instead of API routes — explicitly ask Claude to save that rule to memory. Next time you open the project, it'll know.

Asking Claude to save a rule to the CLAUDE.md file — always use server actions instead of API routes

Reference project docs. If you have documentation in your project that you want Claude to reference, use the @ symbol with the file path:

markdown
## README.md

Please read if you need more info: @README.md

Start without one. We recommend starting a project without a CLAUDE.md file so you can see where you constantly have to course-correct the model. This keeps your CLAUDE.md compact and focused on only the necessary information. When you're ready, run /init to have Claude generate one for you.

Try it now

Pick a project with no CLAUDE.md and run /init. Read what Claude wrote and cut any line you wouldn't bother telling a new teammate. Add one correction you find yourself repeating, then start a new session and ask for something that correction covers. Did Claude follow it?

Recap

The difference between a frustrating Claude Code session and a productive one often comes down to context — and the CLAUDE.md file is how you provide that context. Start with your stack, your preferences, and your commands, then build from there as you go.