Loading

The explore → plan → code → commit workflow

Lesson 58 min
Loading

The explore → plan → code → commit workflow

SummaryTranscript

If you take one thing away from this course, let it be this workflow: Explore, Plan, Code, and Commit. Without it, most people jump straight to asking Claude to write code — which means more course-correcting later on.

Explore and Plan

The fastest way to handle these first two steps is with Plan Mode. In plan mode, Claude can't edit files. It reads files and runs shell commands to explore, gathering information about how it will tackle the implementation.

To enter plan mode, press Shift + Tab until the status bar shows plan mode on. Then write a prompt like:

Claude Code status bar showing plan mode on with shift+tab to cycle

I need to add WebP conversion to our image upload pipeline. Figure out where in the pipeline it should happen, whether we need new dependencies, and how to approach it.

Claude will read relevant files, run some web searches, and give you a plan of action. Review it and decide if it meets your criteria. If not, ask it to revise specific areas.

Claude Code presenting the plan with options to approve, revise areas, or ask questions

This is the best place to course-correct because it's before any code is written. You can also run the explore subagent without being in plan mode if you just want a general summary of your codebase without intending to make changes afterward.

Code

Once the plan looks good, select "approve" to accept it and let Claude work through the list items. Your permission mode determines how Claude proceeds: it can ask you at each step, auto-accept file edits, or run in auto mode with a background safety check screening most actions.

Claude will do its best to troubleshoot before considering the plan "finished," but at times you'll need to step in. This is the benefit of working with Plan Mode — after execution, you also have the context of how you got to the results, which helps guide Claude's next decisions.

A few tips to make the coding phase smoother:

  • Define success criteria. For Claude to be confident in its results, it needs to be clear on what "correct" looks like. Make this explicit when writing your plan.

  • Add tools. Tools that help Claude complete its goals remove a lot of back and forth. For example, if you're building web UIs, install the Claude in Chrome extension so Claude Code can control a browser tab and test the UI directly.

    The Claude in Chrome extension page in the Chrome Web Store

  • Include a test suite. Give Claude a test suite it can continuously validate against. Claude can even write tests for you. Before handing this off, make sure the tests are a reliable source of truth to avoid false positives.

Commit

Once you've tested the changes yourself and are happy with the results, it's time to push your code. Before you commit, run a subagent code reviewer to look at your work. A subagent gets a fresh pair of eyes on the codebase — it doesn't carry the bias the main agent might have from the session.

A code-reviewer subagent running in Claude Code, reading files and reviewing recent changes

Then get Claude to generate a commit message in your style. Rinse and repeat.

Recap

To be effective with Claude Code, follow the Explore, Plan, Code, and Commit workflow:

  • Explore gives Claude the relevant context it needs for your project.
  • Plan creates a plan of action that Claude uses to measure success.
  • Code is the back and forth between you and Claude before settling on the final outcome.
  • Commit helps you review and push your code so you can start on your next feature.