Loading

What is Claude Code?

Lesson 15 min
Loading

What is Claude Code?

SummaryTranscript

Claude Code is an agentic coding tool that understands your codebase, edits your files, runs commands, and integrates with your existing developer tools to help you get things done faster. It's available in your terminal, Visual Studio Code, the Claude Desktop app, on the web, and in JetBrains IDEs.

What Separates Claude Code from Claude?

If you've used Claude.ai before, you might be wondering what makes Claude Code different. Unlike Claude.ai, Claude Code has direct access to your files, your terminal, and your entire codebase. Instead of copying and pasting code back and forth, it goes in and does the work itself.

The key differentiator is that Claude Code works as an AI Agent.

What is an Agent?

An AI Agent is software that can interact with its environment and perform actions to complete a defined goal. At its core, this works by having a large language model operating in a loop in real time. AI Agents can have access to tools, external services, or even other AI Agents to help reach their goals.

What Can Claude Code Actually Do?

Here's what that looks like in practice:

  • Read and understand your codebase. You can ask Claude Code to explain a feature or trace a bug throughout your code.
  • Edit files across your project. Claude Code can refactor a function and update every file that references it.
  • Run terminal commands. It can execute your build script, run your tests, install packages, and use the output to decide what to do next.
  • Search the web. If it needs documentation or the latest API references, it can look that up for you.

Using Claude Code Effectively

To use Claude Code effectively, keep these three concepts in mind:

The context window. Think of this as Claude's working memory. It can hold a lot, but not everything at once. This is where the "agentic" aspect comes in — Claude finds strategic ways to locate answers within your codebase without loading the entire thing into context.

You control its permissions. Claude Code's permission modes let you choose how hands-on to be: it can ask you before running commands or making changes, or run in auto mode, where a background safety check screens most actions instead. You're always in control, whether you prefer a hands-on or hands-off approach.

It can make mistakes. Just like any tool, Claude Code isn't perfect. It might misunderstand your intent, introduce a bug, or over-engineer a solution. Staying in the loop helps you catch these early.

Recap

Claude Code is an agentic coding tool. It reads your codebase, edits your files, runs commands, and connects to external tools to help you ship faster. You can use it today in your terminal, VS Code, JetBrains, and the Claude Desktop app.