Loading

Your first prompt

Lesson 46 min
Loading

Your first prompt

SummaryTranscript

You talk to Claude Code like you would any AI assistant. When entering your prompt, here are some things to consider that can both protect you and make things easier.

Choosing a Permission Mode

You can choose how much oversight to keep while Claude works. Press Shift + Tab to cycle between modes.

  • Manual mode: Claude asks permission each time it wants to edit a file or run a command.
  • Auto-accept mode: File edits and common filesystem commands like mkdir, mv, and rm are automatically approved, but other commands still require your permission.
  • Auto mode: Claude works without routine permission prompts while a background safety check screens most actions; when something is blocked, Claude usually finds a safer approach or asks you for the go-ahead.

There's no right or wrong answer — it's whatever you're comfortable with.

Claude Code in auto-accept mode, reading files and working through a task

Plan Mode

Within the Shift + Tab menu is Plan Mode. Plan mode takes your prompt, then reads files and runs shell commands to analyze your codebase and research your suggested implementation, without editing your source files. It will ask clarifying questions along the way, then return a detailed plan it can execute.

Plan mode is great for planning complex changes or doing a safe code review. Many times you'll be asking Claude to handle multi-step implementations toward a feature, and this is exactly where Plan Mode excels.

Claude Code with plan mode on, showing the status bar indicator

Example: Add a Dark Mode Toggle

Let's walk through an example. Say you have an application that needs a dark mode toggle. Open the root directory of your project and run claude. Press Shift + Tab until the status bar shows plan mode on, then write a prompt like:

My app needs a dark mode implemented across the entire app. Can you create a toggle switch on the header that allows a user to toggle between light mode and dark mode? I need you to find a good contrast color that works based on my existing light theme.

Entering the dark mode prompt in Claude Code with plan mode enabled

Let Claude plan it out. After reviewing the plan, if it looks good, accept it and let Claude work through it — depending on your permission mode, it may check in with you along the way. At the end, you can see exactly what Claude did and how it reached its conclusions.

Try it now

Open a project you know well and run claude. Press Shift + Tab until the status bar shows plan mode on, then ask for one small change you'd make anyway. Before you accept the plan, check it: does it name the files you expected? If not, tell Claude what it missed and read the new plan.

Recap

When using Claude Code, try to be as descriptive as possible with your prompt. If you want to stay in the loop at every step, you can. Use Plan Mode to let Claude dig into the details of what you want to achieve before executing on any code.